# Understanding Authorization in MCP
Source: https://modelcontextprotocol.io/docs/2026-07-28/tutorials/security/authorization

Learn how to implement secure authorization for MCP servers using OAuth 2.1 to protect sensitive resources and operations

Authorization in the Model Context Protocol (MCP) secures access to sensitive resources and operations exposed by MCP servers. If your MCP server handles user data or administrative actions, authorization lets only permitted users reach its endpoints.

MCP authorization follows [OAuth 2.1](https://datatracker.ietf.org/doc/html/draft-ietf-oauth-v2-1-13) and works with any authorization or identity system that meets its requirements. This guide explains the flow, then shows how to protect a small server. The full requirements are in the [Authorization specification](/specification/2026-07-28/basic/authorization).

## When Should You Use Authorization?

Authorization is **optional** for MCP servers. It is strongly recommended when:

* Your server works with user-specific data such as emails, documents, or databases
* You need to audit who performed which actions
* Your server grants access to its APIs that require user consent
* You're building for enterprise environments with strict access controls
* You want to rate-limit or track usage per user

> [!TIP]
>
> **Authorization for Local MCP Servers**
>
> The OAuth flow in this guide is for HTTP-based transports. Servers that use the [stdio transport](/specification/2026-07-28/basic/transports/stdio) should retrieve credentials from the environment instead. They run locally, so they can also use credentials from libraries embedded in the server.

## The Authorization Flow: Step by Step

Three parties take part. Your **MCP server** is an OAuth resource server. In this role it validates access tokens and doesn't issue them. The **MCP client** is an OAuth client acting on behalf of a user. The **authorization server** authenticates the user and issues tokens for your MCP server. It can be a separate service or be hosted together with the MCP server.

```mermaid theme={null}
sequenceDiagram
    participant B as Browser
    participant C as MCP Client
    participant M as MCP Server
    participant A as Authorization Server

    C->>M: MCP request without a token
    M-->>C: 401 with WWW-Authenticate
    C->>M: GET Protected Resource Metadata
    M-->>C: authorization_servers, scopes_supported
    C->>A: GET authorization server metadata
    A-->>C: Endpoints and capabilities
    Note over C,A: Client identifies itself:<br/>pre-registered ID or metadata document
    Note over C: Record the issuer
    C->>B: Open authorization URL<br/>(PKCE challenge, resource, scope)
    B->>A: User logs in and consents
    A-->>B: Redirect with code and iss
    B->>C: Authorization code
    Note over C: Validate iss
    C->>A: Code, PKCE verifier, resource
    A-->>C: Access token for this MCP server
    C->>M: MCP request with the token
    M-->>C: MCP response
```

**1. Initial Request**

When a client sends a request without a valid token, your server responds with `401 Unauthorized`. The `WWW-Authenticate` header can point to the [Protected Resource Metadata (PRM)](https://datatracker.ietf.org/doc/html/rfc9728) document. It should also name the scopes needed to access the resource.

```http theme={null}
HTTP/1.1 401 Unauthorized
WWW-Authenticate: Bearer resource_metadata="https://your-server.com/.well-known/oauth-protected-resource/mcp",
                         scope="mcp:tools"
```

The client should request the scopes named in the challenge. If the challenge names none, it should request everything in the PRM document's `scopes_supported`. If that is missing too, it leaves out the `scope` parameter. See [Scope Selection Strategy](/specification/2026-07-28/basic/authorization#scope-selection-strategy).

A server must include the `resource_metadata` pointer or serve the PRM document at a well-known URI. It can do both. When the pointer is missing, the client first tries `/.well-known/oauth-protected-resource` followed by the path of the MCP endpoint. It then tries the same URL without the path. See [Protected Resource Metadata Discovery Requirements](/specification/2026-07-28/basic/authorization/authorization-server-discovery#protected-resource-metadata-discovery-requirements).

**2. Protected Resource Metadata Discovery**

The client fetches the PRM document to learn which authorization servers the MCP server trusts. `authorization_servers` must contain at least one entry.

```json theme={null}
{
  "resource": "https://your-server.com/mcp",
  "authorization_servers": ["https://auth.your-server.com"],
  "scopes_supported": ["mcp:tools"]
}
```

`resource` identifies your MCP server. Use the exact URL that clients connect to. [RFC 9728 Section 3.3](https://datatracker.ietf.org/doc/html/rfc9728#section-3.3) says clients must not use a document whose `resource` doesn't match.

**3. Authorization Server Discovery**

The client picks an authorization server and fetches its metadata. The metadata can be at an [OAuth 2.0 Authorization Server Metadata](https://datatracker.ietf.org/doc/html/rfc8414) or an [OpenID Connect Discovery](https://openid.net/specs/openid-connect-discovery-1_0.html) URL. Clients must support both and try the URLs in the [order the specification defines](/specification/2026-07-28/basic/authorization/authorization-server-discovery#authorization-server-metadata-discovery).

```json theme={null}
{
  "issuer": "https://auth.your-server.com",
  "authorization_endpoint": "https://auth.your-server.com/authorize",
  "token_endpoint": "https://auth.your-server.com/token",
  "jwks_uri": "https://auth.your-server.com/jwks",
  "response_types_supported": ["code"],
  "grant_types_supported": ["authorization_code", "refresh_token"],
  "token_endpoint_auth_methods_supported": ["none"],
  "code_challenge_methods_supported": ["S256"],
  "client_id_metadata_document_supported": true,
  "authorization_response_iss_parameter_supported": true
}
```

The client must check two of these values:

* `issuer` must be identical to the issuer identifier used to build the metadata URL. If it isn't, the client must not use the document.
* `code_challenge_methods_supported` must be present. If it's absent, the client must refuse to proceed, because the authorization server doesn't support PKCE.

**4. Client Registration**

The client needs a client ID that the authorization server accepts. The
options are summarized in [Client Registration
Approaches](#client-registration-approaches).

**5. User Authorization**

The client opens a browser at the `authorization_endpoint`. The request includes a [PKCE](https://datatracker.ietf.org/doc/html/draft-ietf-oauth-v2-1-13#section-7.5.2) `code_challenge` and the `resource` parameter ([RFC 8707](https://datatracker.ietf.org/doc/html/rfc8707)), set to the MCP server's URL:

```http theme={null}
GET /authorize?response_type=code
    &client_id=https%3A%2F%2Fapp.example.com%2Foauth%2Fclient-metadata.json
    &redirect_uri=http%3A%2F%2F127.0.0.1%3A8090%2Fcallback
    &scope=mcp%3Atools
    &resource=https%3A%2F%2Fyour-server.com%2Fmcp
    &code_challenge=E9Melhoa2OwvFrEMTJguCHaoeK1t8URWbuGJSstw-cM
    &code_challenge_method=S256
    &state=af0ifjsldkj HTTP/1.1
Host: auth.your-server.com
```

The line breaks in this example are only there to make it easier to read.

After the user logs in and consents, the authorization server redirects back to the client with a `code` and the `state`. If it supports [RFC 9207](https://datatracker.ietf.org/doc/html/rfc9207), it also returns `iss`.

Before it opens the browser, the client must record the `issuer` from the validated metadata. Before it exchanges the code, it must [validate `iss`](/specification/2026-07-28/basic/authorization#authorization-response-validation) against that issuer, without normalizing either value. If the authorization server advertises support for `iss`, the client must reject a response that leaves it out. The same check applies to error responses. If it fails, the client must not act on the error or display it.

The client should also discard a response whose `state` is missing or different from the value it sent.

The client then sends the code, the PKCE verifier, and the same `resource` value to the `token_endpoint`. It receives an access token, and the authorization server can choose to return a refresh token too:

```json theme={null}
{
  "access_token": "eyJhbGciOiJSUzI1NiIs...",
  "token_type": "Bearer",
  "expires_in": 3600,
  "scope": "mcp:tools"
}
```

**6. Making Authenticated Requests**

The client sends the access token in the `Authorization` header of **every** HTTP request, and never in the URL:

```http theme={null}
POST /mcp HTTP/1.1
Host: your-server.com
Authorization: Bearer eyJhbGciOiJSUzI1NiIs...
Content-Type: application/json
Accept: application/json, text/event-stream
MCP-Protocol-Version: 2026-07-28
Mcp-Method: tools/list

{
  "jsonrpc": "2.0",
  "id": 1,
  "method": "tools/list",
  "params": {
    "_meta": {
      "io.modelcontextprotocol/protocolVersion": "2026-07-28",
      "io.modelcontextprotocol/clientInfo": {
        "name": "ExampleClient",
        "version": "1.0.0"
      },
      "io.modelcontextprotocol/clientCapabilities": {}
    }
  }
}
```

Before it processes the request, the MCP server validates the token and checks that the token was issued for this server. An invalid or expired token gets a `401`.

If the token is valid but lacks a scope, the server should respond with `403 Forbidden` and an `insufficient_scope` challenge:

```http theme={null}
HTTP/1.1 403 Forbidden
WWW-Authenticate: Bearer error="insufficient_scope",
                         scope="mcp:tools",
                         resource_metadata="https://your-server.com/.well-known/oauth-protected-resource/mcp"
```

The client should then start a [step-up authorization flow](/specification/2026-07-28/basic/authorization#step-up-authorization-flow). It requests the scopes in the challenge together with the scopes it requested before, and it should limit how often it retries.

## Client Registration Approaches

| Approach | When to Use |
| - | - |
| **Pre-registration** | The client already has credentials for this authorization server |
| **Client ID Metadata Documents** | Client and server have no prior relationship (most common) |

A client that supports both should try them in that order. If neither is available, it should ask the user to enter the client ID, and the client secret if there is one, of a client registered with the authorization server. See [Client Registration](/specification/2026-07-28/basic/authorization/client-registration).

> [!WARNING]
>
> Dynamic Client Registration (DCR) is [deprecated](/specification/2026-07-28/deprecated) as of protocol version `2026-07-28`. New implementations should use [Client ID Metadata Documents](#client-id-metadata-documents) (CIMD) instead.
>
> Existing clients can [fall back to DCR](/specification/2026-07-28/basic/authorization/client-registration#dynamic-client-registration) before asking the user for a client ID and secret. This is applicable if the authorization server doesn't support CIMD and allows clients to register at runtime through its `registration_endpoint`.

### Client ID Metadata Documents

With a [Client ID Metadata Document](https://datatracker.ietf.org/doc/html/draft-ietf-oauth-client-id-metadata-document-00) (CIMD), the client uses an HTTPS URL as its `client_id` and hosts a JSON document there. The authorization server fetches the document and validates it when it receives an authorization request.

```json theme={null}
{
  "client_id": "https://app.example.com/oauth/client-metadata.json",
  "client_name": "Example MCP Client",
  "redirect_uris": ["http://127.0.0.1:8090/callback"],
  "application_type": "native",
  "grant_types": ["authorization_code", "refresh_token"],
  "response_types": ["code"],
  "token_endpoint_auth_method": "none"
}
```

The URL must use `https` and contain a path, such as `/oauth/client-metadata.json`. The document must contain at least `client_id`, `client_name`, and `redirect_uris`, and its `client_id` must match the URL exactly.

Authorization servers advertise support with `"client_id_metadata_document_supported": true`. A client can use the same client ID with every authorization server that supports CIMD. It doesn't need to register again if your MCP server changes authorization servers.

### Pre-registration

The client ID is set up in advance, along with credentials if they're needed. They can be built into the client or entered by the user.

Credentials belong to the authorization server that issued them. Clients must store them by `issuer` and never use them with another one. See [Authorization Server Binding](/specification/2026-07-28/basic/authorization/client-registration#authorization-server-binding).

## Choosing an Authorization Server

Use an existing identity provider or authorization server product. Client registration happens between the client and the authorization server, so your MCP server needs no registration code.

Check these points before you choose one:

* **Audience.** Your MCP server must reject tokens that weren't issued for it. The `resource` value from the client should become the token's audience, which is the `aud` claim in a JWT. Some products need a setting for this, or let you configure the audience on a scope instead. Others always use their own identifier. In that case, compare the audience with that identifier, and keep your server's URL as the PRM `resource`. The identifier must belong to this MCP server only, so don't share one application registration between servers.
* **Metadata.** It must serve metadata through RFC 8414 or OpenID Connect Discovery. The metadata must contain `code_challenge_methods_supported`. Look at the real document, because some products support PKCE but leave this value out, and clients that follow the specification then refuse to connect.
* **CIMD.** It should support CIMD, which it advertises with `client_id_metadata_document_supported`. In some products you have to enable this, or list the client domains you accept.
* **Token format.** The examples below need signed JWT access tokens. Otherwise, you need another way to validate tokens, such as a vendor SDK or an introspection endpoint.
* **Public clients.** Many MCP clients have no secret. The authorization server must accept them, and its `token_endpoint_auth_methods_supported` should contain `none`.
* **Scopes.** Define a scope such as `mcp:tools` and make it available to the clients that will connect. Some products add a prefix to scope names. If yours does, use the full name everywhere the examples use `mcp:tools`. If you define more than one scope, read [Scope Minimization](/docs/2026-07-28/tutorials/security/security_best_practices#scope-minimization), and list only the scopes needed for basic use in `scopes_supported`.
* **Token lifetime.** Access tokens should be short-lived, because a stolen token works until it expires. The authorization server must rotate refresh tokens for public clients.
* **Issuer in responses.** It should return `iss` in authorization responses. If it does, it must advertise `authorization_response_iss_parameter_supported`.

> [!TIP]
>
> **Testing Locally**
>
> You can run an authorization server on your own machine. For example, [Keycloak](https://www.keycloak.org/securing-apps/mcp-authz-server) has experimental support for CIMD and resource indicators. To enable both, start it with `--features=cimd,resource-indicators`. You then have to create a client policy for CIMD and add your server's URL to its resource indicator allow list.

## Implementation Example

The examples below protect an MCP server that has one tool, `add`. Each server runs at `http://localhost:3000/mcp`, requires the `mcp:tools` scope, and accepts JWT access tokens signed with RS256. Before you run one, change these values:

* `ISSUER` is the exact `issuer` value from your authorization server's metadata.
* `METADATA_URL` is the URL of that metadata. If the issuer has a path, as in `https://auth.example.com/tenant1`, the RFC 8414 URL is `https://auth.example.com/.well-known/oauth-authorization-server/tenant1`, and the OpenID Connect URL is usually `https://auth.example.com/tenant1/.well-known/openid-configuration`.
* `RS256` (`RsaSha256` in C#) is the signing algorithm. Change it if your authorization server uses a different one. In Python, the published keys must then have an `alg` value.
* `mcp:tools` is the required scope.
* The expected audience is the server URL. Change it if your authorization server puts its own identifier in `aud`. It is the `audience` option in TypeScript and Python, and `ValidAudience` in C#.

In the C# example, the first two are called `issuer` and `metadataUrl`. The TypeScript and Python examples fetch the metadata at startup, so they exit if the authorization server can't be reached.

> [tab] TypeScript
>
> Install the [TypeScript SDK](https://ts.sdk.modelcontextprotocol.io/v2/) packages, a JWT library, and Zod 4:
>
> ```bash theme={null}
> npm install @modelcontextprotocol/server@^2.3.0 @modelcontextprotocol/express@^2.0.2 \
>   @modelcontextprotocol/node express jose zod@4
> npm install --save-dev tsx @types/express
> ```
>
> Set `"type": "module"` in `package.json`, and create `server.ts`:
>
> ```typescript theme={null}
> import {
>   createMcpExpressApp,
>   getOAuthProtectedResourceMetadataUrl,
>   mcpAuthMetadataRouter,
>   requireBearerAuth,
> } from "@modelcontextprotocol/express";
> import { toNodeHandler } from "@modelcontextprotocol/node";
> import {
>   createMcpHandler,
>   McpServer,
>   OAuthError,
>   OAuthErrorCode,
> } from "@modelcontextprotocol/server";
> import type { AuthInfo, OAuthMetadata } from "@modelcontextprotocol/server";
> import { createRemoteJWKSet, errors, jwtVerify } from "jose";
> import * as z from "zod";
>
> // The authorization server's issuer identifier, and where it publishes metadata
> const ISSUER = "https://auth.example.com";
> const METADATA_URL =
>   "https://auth.example.com/.well-known/oauth-authorization-server";
>
> // The URL clients connect to, which is also the audience of their tokens
> const MCP_SERVER_URL = new URL("http://localhost:3000/mcp");
>
> const metadataResponse = await fetch(METADATA_URL);
> if (!metadataResponse.ok) {
>   throw new Error(`Metadata request failed: ${metadataResponse.status}`);
> }
> const oauthMetadata = (await metadataResponse.json()) as OAuthMetadata;
> if (oauthMetadata.issuer !== ISSUER) {
>   throw new Error(`Unexpected issuer: ${oauthMetadata.issuer}`);
> }
> const jwks = createRemoteJWKSet(new URL(String(oauthMetadata.jwks_uri)));
>
> // Errors that mean the keys could not be fetched, not that the token is bad
> const JWKS_OUTAGE = [
>   "ERR_JWKS_TIMEOUT",
>   "ERR_JWKS_INVALID",
>   "ERR_JOSE_GENERIC",
> ];
>
> async function verifyAccessToken(token: string): Promise<AuthInfo> {
>   try {
>     const { payload } = await jwtVerify(token, jwks, {
>       algorithms: ["RS256"],
>       issuer: ISSUER,
>       audience: MCP_SERVER_URL.href,
>       requiredClaims: ["exp"],
>       clockTolerance: 30,
>     });
>
>     return {
>       token,
>       clientId: String(payload.client_id ?? payload.azp ?? ""),
>       scopes: typeof payload.scope === "string" ? payload.scope.split(" ") : [],
>       expiresAt: payload.exp,
>       // jwtVerify has checked that the token's audience is this server
>       resource: MCP_SERVER_URL,
>       extra: { sub: payload.sub },
>     };
>   } catch (error) {
>     // requireBearerAuth answers 401 for an OAuthError with this code, and 500
>     // for any other exception.
>     if (
>       error instanceof errors.JOSEError &&
>       !JWKS_OUTAGE.includes(error.code)
>     ) {
>       throw new OAuthError(OAuthErrorCode.InvalidToken, "Invalid access token");
>     }
>     console.error("Could not verify the token:", error);
>     throw error;
>   }
> }
>
> function createServer() {
>   const server = new McpServer({ name: "math", version: "1.0.0" });
>
>   server.registerTool(
>     "add",
>     {
>       description: "Add two numbers together",
>       inputSchema: z.object({ a: z.number(), b: z.number() }),
>     },
>     async ({ a, b }) => ({
>       content: [{ type: "text", text: String(a + b) }],
>     }),
>   );
>
>   return server;
> }
>
> const app = createMcpExpressApp();
>
> app.use(
>   mcpAuthMetadataRouter({
>     oauthMetadata,
>     resourceServerUrl: MCP_SERVER_URL,
>     scopesSupported: ["mcp:tools"],
>   }),
> );
>
> const requireAuth = requireBearerAuth({
>   verifier: { verifyAccessToken },
>   requiredScopes: ["mcp:tools"],
>   expectedResource: MCP_SERVER_URL,
>   resourceMetadataUrl: getOAuthProtectedResourceMetadataUrl(MCP_SERVER_URL),
> });
>
> const handler = toNodeHandler(createMcpHandler(createServer));
> app.all("/mcp", requireAuth, (req, res) => void handler(req, res, req.body));
>
> app.listen(3000, "127.0.0.1", (error) => {
>   if (error) throw error;
>   console.log(`MCP server listening on ${MCP_SERVER_URL}`);
> });
> ```
>
> * `mcpAuthMetadataRouter` serves the PRM document at `/.well-known/oauth-protected-resource/mcp`. It also mirrors the authorization server metadata for older clients that look for it on the MCP server.
> * `requireBearerAuth` runs your verifier on every request. It answers a missing or invalid token with a `401` challenge, and a missing scope with a `403` challenge.
> * `jwtVerify` checks the signature, issuer, audience, and lifetime. Keep its `audience` option, because `expectedResource` doesn't look at the token. `expectedResource` refuses a token if the verifier reports a different resource or none. It requires `@modelcontextprotocol/express` 2.0.2, and earlier versions ignore it.
> * `createMcpExpressApp` validates the `Host` and `Origin` headers of a server bound to localhost.
>
> Run the server:
>
> ```bash theme={null}
> npx tsx server.ts
> ```
>
> To require a scope for a single tool, see [Require authorization](https://ts.sdk.modelcontextprotocol.io/v2/serving/authorization) in the TypeScript SDK documentation.

> [tab] Python
>
> Install the [Python SDK](https://py.sdk.modelcontextprotocol.io), HTTPX2, and PyJWT with the `crypto` extra that RS256 needs:
>
> ```bash theme={null}
> pip install "mcp>=2.2" "httpx2>=2.5" "pyjwt[crypto]>=2.14"
> ```
>
> Create `server.py`:
>
> ```python theme={null}
> import asyncio
>
> import httpx2
> import jwt
>
> from mcp.server import MCPServer
> from mcp.server.auth.provider import AccessToken, TokenVerifier
> from mcp.server.auth.settings import AuthSettings
>
> # The authorization server's issuer identifier, and where it publishes metadata
> ISSUER = "https://auth.example.com"
> METADATA_URL = "https://auth.example.com/.well-known/oauth-authorization-server"
>
> # The URL clients connect to, which is also the audience of their tokens
> MCP_SERVER_URL = "http://localhost:3000/mcp"
>
>
> class JWTTokenVerifier(TokenVerifier):
>     def __init__(self) -> None:
>         metadata = httpx2.get(METADATA_URL).raise_for_status().json()
>         if metadata["issuer"] != ISSUER:
>             raise RuntimeError(f"Unexpected issuer: {metadata['issuer']}")
>         self.jwks_client = jwt.PyJWKClient(metadata["jwks_uri"], timeout=5)
>
>     async def verify_token(self, token: str) -> AccessToken | None:
>         try:
>             # PyJWKClient blocks while it fetches keys, so keep it off the event loop
>             signing_key = await asyncio.to_thread(
>                 self.jwks_client.get_signing_key_from_jwt, token
>             )
>             claims = jwt.decode(
>                 token,
>                 signing_key,
>                 algorithms=["RS256"],
>                 issuer=ISSUER,
>                 audience=MCP_SERVER_URL,
>                 leeway=30,
>                 options={"require": ["exp"]},
>             )
>         except jwt.PyJWKClientConnectionError:
>             # An unreachable JWKS endpoint is an outage, not an invalid token
>             raise
>         except jwt.PyJWTError:
>             return None
>
>         scope = claims.get("scope")
>
>         return AccessToken(
>             token=token,
>             client_id=claims.get("client_id") or claims.get("azp") or "",
>             scopes=scope.split() if isinstance(scope, str) else [],
>             expires_at=int(claims["exp"]),
>             # jwt.decode has checked that the token's audience is this server
>             resource=MCP_SERVER_URL,
>             subject=claims.get("sub"),
>             claims=claims,
>         )
>
>
> mcp = MCPServer(
>     "Math",
>     token_verifier=JWTTokenVerifier(),
>     # model_validate keeps ISSUER as it is. AnyHttpUrl(ISSUER) would add a trailing
>     # slash, and the issuer is compared character by character.
>     auth=AuthSettings.model_validate(
>         {
>             "issuer_url": ISSUER,
>             "resource_server_url": MCP_SERVER_URL,
>             "required_scopes": ["mcp:tools"],
>             "validate_token_resource": True,
>         }
>     ),
> )
>
>
> @mcp.tool()
> def add(a: float, b: float) -> float:
>     """Add two numbers together."""
>     return a + b
>
>
> if __name__ == "__main__":
>     mcp.run(transport="streamable-http", port=3000)
> ```
>
> * The SDK serves the PRM document at `/.well-known/oauth-protected-resource/mcp` and builds it from `AuthSettings`.
> * Returning `None` from `verify_token` produces a `401` challenge. A token without one of `required_scopes` gets a `403` challenge.
> * `jwt.decode` checks the signature, issuer, audience, and lifetime. Keep its `audience` argument, because `validate_token_resource` doesn't look at the token. It makes the SDK refuse a token if `AccessToken.resource` isn't `resource_server_url`. It requires version 2.2, and earlier versions ignore it.
> * The SDK doesn't put `scope` in its challenges. After a `401`, clients find the scopes in `scopes_supported` instead. After a `403`, some clients request only the scopes they already have, so step-up authorization might not get the missing scope.
>
> Run the server:
>
> ```bash theme={null}
> python server.py
> ```
>
> For more details, see [Authorization](https://py.sdk.modelcontextprotocol.io/run/authorization/) in the Python SDK documentation.

> [tab] C#
>
> This example uses the [C# SDK](https://csharp.sdk.modelcontextprotocol.io) and ASP.NET Core's JWT bearer authentication on .NET 10. Create `ProtectedMcpServer.csproj`:
>
> ```xml theme={null}
> <Project Sdk="Microsoft.NET.Sdk.Web">
>
>   <PropertyGroup>
>     <TargetFramework>net10.0</TargetFramework>
>     <Nullable>enable</Nullable>
>     <ImplicitUsings>enable</ImplicitUsings>
>   </PropertyGroup>
>
>   <ItemGroup>
>     <PackageReference Include="Microsoft.AspNetCore.Authentication.JwtBearer" Version="10.0.14" />
>     <PackageReference Include="ModelContextProtocol.AspNetCore" Version="2.4.0" />
>   </ItemGroup>
>
> </Project>
> ```
>
> Create `Program.cs`:
>
> ```csharp theme={null}
> using System.ComponentModel;
> using Microsoft.AspNetCore.Authentication.JwtBearer;
> using Microsoft.IdentityModel.Tokens;
> using ModelContextProtocol.Server;
>
> // The authorization server's issuer identifier, and where it publishes metadata
> var issuer = "https://auth.example.com";
> var metadataUrl = "https://auth.example.com/.well-known/oauth-authorization-server";
>
> // The URL clients connect to, which is also the audience of their tokens
> var mcpServerUrl = "http://localhost:3000/mcp";
>
> var serverOrigin = new Uri(mcpServerUrl).GetLeftPart(UriPartial.Authority);
> var mcpPath = new Uri(mcpServerUrl).AbsolutePath.TrimEnd('/');
> var resourceMetadataUrl = $"{serverOrigin}/.well-known/oauth-protected-resource{mcpPath}";
>
> // Browser origins and host names that the server doesn't reject
> string[] allowedOrigins = [serverOrigin];
> var allowedHosts = "localhost;127.0.0.1;[::1]";
>
> var builder = WebApplication.CreateBuilder(args);
> builder.Configuration["AllowedHosts"] = allowedHosts;
>
> builder.Services.AddAuthentication(JwtBearerDefaults.AuthenticationScheme)
> .AddJwtBearer(options =>
> {
>     options.MetadataAddress = metadataUrl;
>     options.BackchannelTimeout = TimeSpan.FromSeconds(5);
>     options.RefreshInterval = TimeSpan.FromSeconds(30);
>     options.MapInboundClaims = false;
>     options.TokenValidationParameters = new TokenValidationParameters
>     {
>         // ValidIssuer alone would also accept the issuer named in the metadata
>         IssuerValidatorUsingConfiguration = (tokenIssuer, _, _, configuration) =>
>             tokenIssuer == issuer && configuration?.Issuer == issuer
>                 ? tokenIssuer
>                 : throw new SecurityTokenInvalidIssuerException("Unexpected issuer"),
>         ValidAudience = mcpServerUrl,
>         IgnoreTrailingSlashWhenValidatingAudience = false,
>         ClockSkew = TimeSpan.FromSeconds(30),
>         NameClaimType = "sub",
>         ValidAlgorithms = [SecurityAlgorithms.RsaSha256],
>     };
>     options.Events = new JwtBearerEvents
>     {
>         // Point clients to the PRM document and name the scope they need
>         OnChallenge = context =>
>         {
>             context.HandleResponse();
>             var error = context.AuthenticateFailure is null ? "" : "error=\"invalid_token\", ";
>             context.Response.StatusCode = StatusCodes.Status401Unauthorized;
>             context.Response.Headers.WWWAuthenticate =
>                 $"Bearer {error}scope=\"mcp:tools\", resource_metadata=\"{resourceMetadataUrl}\"";
>             return Task.CompletedTask;
>         },
>         // If the signing keys were never downloaded, this throws and the client gets a 500
>         OnAuthenticationFailed = context => context.Options.ConfigurationManager!
>             .GetConfigurationAsync(context.HttpContext.RequestAborted),
>         // Tell clients which scope they need when a valid token lacks it
>         OnForbidden = context =>
>         {
>             context.Response.Headers.WWWAuthenticate =
>                 $"Bearer error=\"insufficient_scope\", scope=\"mcp:tools\", resource_metadata=\"{resourceMetadataUrl}\"";
>             return Task.CompletedTask;
>         },
>     };
> })
> .AddMcp(options =>
> {
>     options.ResourceMetadata = new()
>     {
>         Resource = mcpServerUrl,
>         AuthorizationServers = { issuer },
>         ScopesSupported = ["mcp:tools"],
>     };
> });
>
> builder.Services.AddAuthorizationBuilder()
>     .AddPolicy("mcp:tools", policy => policy
>         .RequireAuthenticatedUser()
>         .RequireAssertion(context => context.User.FindAll("scope")
>             .SelectMany(claim => claim.Value.Split(' '))
>             .Contains("mcp:tools")));
>
> builder.Services.AddMcpServer()
>     .WithHttpTransport()
>     .WithTools<MathTools>();
>
> var app = builder.Build();
>
> // Reject browser requests from other origins, which protects against DNS rebinding
> app.Use(async (context, next) =>
> {
>     var origin = context.Request.Headers.Origin.ToString();
>     if (origin.Length > 0 && context.Request.Path.StartsWithSegments(mcpPath)
>         && !allowedOrigins.Contains(origin))
>     {
>         context.Response.StatusCode = StatusCodes.Status403Forbidden;
>         return;
>     }
>     await next();
> });
>
> app.UseAuthentication();
> app.UseAuthorization();
>
> app.MapMcp(mcpPath).RequireAuthorization("mcp:tools");
>
> app.Run("http://localhost:3000");
>
> [McpServerToolType]
> public sealed class MathTools
> {
>     [McpServerTool, Description("Add two numbers together.")]
>     public static double Add(double a, double b) => a + b;
> }
> ```
>
> * `AddMcp` serves the PRM document at `/.well-known/oauth-protected-resource/mcp`.
> * `AddJwtBearer` downloads the signing keys and validates the signature, issuer, audience, and lifetime. By default it accepts tokens for five minutes after they expire, so the example sets `ClockSkew`. The example sets `MetadataAddress` because the `Authority` option only looks for OpenID Connect Discovery metadata.
> * The `mcp:tools` policy enforces the scope. `RequireAuthorization()` on its own accepts any valid token.
> * `OnChallenge` and `OnForbidden` write the `401` and `403` challenges. The SDK's own `401` challenge has no `scope`, and behind a proxy its `resource_metadata` URL can be wrong. It sends no `403` challenge.
> * JWT bearer authentication only downloads metadata over HTTPS. With any other URL, requests fail with a `500`. If your local authorization server uses plain HTTP, set `options.RequireHttpsMetadata = false` in `AddJwtBearer`. Do this only in development.
> * `OnAuthenticationFailed` makes the server answer `500` if it has never been able to download the signing keys. Without it, ASP.NET Core answers `401`.
> * ASP.NET Core downloads the signing keys again every 12 hours, or when it sees an unknown key. It answers `401` for an unknown key until the download is done. By default it does this at most once every five minutes, so a new key can be refused for that long. The example sets `RefreshInterval` to shorten this.
> * The [transport specification](/specification/2026-07-28/basic/transports/streamable-http) requires servers to validate the `Origin` header. The SDK doesn't do this, so the example does it in middleware.
>
> Run the server:
>
> ```bash theme={null}
> dotnet run
> ```
>
> For per-tool authorization with `[Authorize]`, see [Identity and Role Propagation](https://csharp.sdk.modelcontextprotocol.io/concepts/identity/identity.html) in the C# SDK documentation. A failed `[Authorize]` check on a tool returns a JSON-RPC error and no `403` challenge, so clients can't start step-up authorization from it.

### Opaque Tokens

If your authorization server issues opaque tokens, use its SDK or validation API if it has one. If it supports [token introspection](https://datatracker.ietf.org/doc/html/rfc7662), its metadata lists the endpoint as `introspection_endpoint`.

> [!NOTE]
>
> To call the introspection endpoint, your MCP server needs its own credentials
> at the authorization server, with permission to introspect tokens issued for
> it. Without that permission, the authorization server might report valid
> tokens as inactive instead of returning an error.

With introspection, reject the token unless the response meets all of these:

| Field | Requirement |
| - | - |
| `active` | Must be `true`. |
| `aud` | Must be present and contain the expected audience, usually your server's URL. |
| `exp` | Must be in the future. |

Don't reject a token for a missing scope. Pass its `scope` values to the SDK, which answers a missing scope with a `403` challenge, so the client can request it. Rejecting the token produces a `401`.

> [!NOTE]
>
> RFC 7662 makes `aud`, `scope`, and `exp` optional. Check that your
> authorization server returns them, and enable any that it omits. Reject a
> token whose response lacks `aud` or `exp`.

If the introspection endpoint can't be reached or returns an error, answer the client with a `5xx`. A `401` makes the client sign the user in again. This includes a `401` from the introspection endpoint, which means the authorization server rejected your MCP server's credentials.

If you cache tokens or results, encrypt the tokens and delete each entry by the time its token expires.

With the TypeScript and Python SDKs, validate the token in your verifier. With `expectedResource` (TypeScript) or `validate_token_resource` (Python) set, as in the examples above, the SDK compares the `resource` value your verifier returns with your server's URL. It doesn't check the token's audience, so check `aud` before you return `resource`. If introspection fails, throw from the verifier and the client gets a `5xx`. In TypeScript, throw an error that isn't an `OAuthError`. In Python, raise an exception instead of returning `None`.

For MCP servers written in C#, use your authorization server's ASP.NET Core library in place of `AddJwtBearer`, if one exists. Otherwise, if the authorization server supports introspection, use `AddOAuth2Introspection` from the [`Duende.AspNetCore.Authentication.OAuth2Introspection`](https://www.nuget.org/packages/Duende.AspNetCore.Authentication.OAuth2Introspection) package. With this handler:

* Check `aud` in the `OnTokenValidated` event. The handler doesn't validate it.
* In `OnAuthenticationFailed`, check `context.Error` and throw unless the token is inactive, so the client gets a `500`. The handler answers an introspection failure with a `401`, the same as an inactive token.
* Write the `401` and `403` challenges elsewhere, such as in an `IAuthorizationMiddlewareResultHandler`. The handler has no `OnChallenge` or `OnForbidden` event, and its `401` has no `WWW-Authenticate` header.

### Deploying Beyond Localhost

Change the server URL to the exact `https` URL that clients connect to. It is used as the PRM `resource` and as the expected audience. If its path isn't `/mcp`, change the route too. It is the `app.all` path in TypeScript and the `streamable_http_path` argument of `mcp.run` in Python. The C# example takes it from the URL. In TypeScript, `new URL()` adds a trailing slash to a URL that has no path, and the token's `aud` then has to include it.

Clients must reach your server over HTTPS. The examples serve plain HTTP, so put them behind a reverse proxy or load balancer that terminates TLS and keeps the original `Host` header. If it runs on the same machine, keep listening on localhost and change only the accepted hosts and origins.

The examples listen only on localhost and reject requests with any other `Host` header. Configure the hosts and browser origins you accept:

* **TypeScript**: Pass `host`, `allowedHosts`, and `allowedOrigins` to `createMcpExpressApp`, and change the address given to `app.listen`. Both lists take host names without a scheme or port. If no browser client connects, pass an empty `allowedOrigins` list, because the SDK doesn't check `Origin` without it. Set `NODE_ENV=production` so that Express doesn't send stack traces to clients.
* **Python**: Pass `host` and a `TransportSecuritySettings` object as `transport_security` to `mcp.run`. Import the class from `mcp.server.transport_security`, and set its `allowed_hosts` and `allowed_origins`. The SDK checks neither header if you change `host` and leave this out. A host must match the `Host` header exactly, including the port if it has one, and an origin must include its scheme. End an entry with `:*` to accept any port.
* **C#**: Change the URL given to `app.Run` to the address to listen on, such as `http://0.0.0.0:3000`. Change `allowedOrigins`, whose entries include the scheme, and `allowedHosts`, whose entries have no scheme or port.

Accepting an origin doesn't enable CORS. Clients that run in a browser also need CORS middleware that answers preflight requests before authentication and exposes the `WWW-Authenticate` header.

This protocol revision has no sessions, so ignore the `Mcp-Session-Id` header if your server supports only this revision. If it also accepts older clients, never use a session ID as proof of who the caller is. See [Session Hijacking](/docs/2025-11-25/tutorials/security/security_best_practices#session-hijacking) in the 2025-11-25 documentation.

## Testing the Server

First check discovery. These requests don't need a token:

```bash theme={null}
curl -i -X POST http://localhost:3000/mcp
curl http://localhost:3000/.well-known/oauth-protected-resource/mcp
```

The first command should print a `401` with a `WWW-Authenticate` header. The second should print the PRM document, which contains your server's URL and your issuer.

Also open your `METADATA_URL` and check that it contains `code_challenge_methods_supported`. Some clients work without it and others refuse to connect.

Then run the full flow with the [MCP Inspector](/docs/2026-07-28/tools/inspector/authorization), which needs Node.js 22.23.4+, 24.22.1+, or 26.12.1+. The command below runs the login flow and calls the tool:

```bash theme={null}
npx @modelcontextprotocol/inspector --cli http://localhost:3000/mcp --transport http \
  --protocol-era modern \
  --client-metadata-url https://app.example.com/oauth/client-metadata.json \
  --method tools/call --tool-name add --tool-arg a=2 b=3
```

`--protocol-era modern` makes the Inspector use the 2026-07-28 protocol.

By default, the Inspector's redirect URI is `http://127.0.0.1:6276/oauth/callback` (change it with `--callback-url`; it must be a loopback address). `--client-metadata-url` is the URL of a metadata document that you host, with this redirect URI in its `redirect_uris`. The authorization server must be able to fetch it. For a pre-registered client, register the redirect URI and use `--client-id` instead, with `--client-secret` if the client has a secret.

You can also connect from a client such as [Visual Studio Code](https://code.visualstudio.com). Run **MCP: Add Server** from the Command Palette, choose HTTP, and enter `http://localhost:3000/mcp`.

> [!NOTE]
>
> **Common Issues**
>
> * **The authorization server rejects the client ID.** It must be able to fetch the `client_id` URL from its own network. If it has a list of trusted client domains, the list must include the URL's host.
> * **The metadata document is invalid.** Its `client_id` must be identical to its URL, including any trailing slash. The redirect URI in the request must be in `redirect_uris`. Authorization servers should accept any port for a loopback IP address, but some compare the port too.
> * **The authorization server rejects the `resource` value.** Register your server's URL exactly as clients send it, including the path and any trailing slash. The error might be `invalid_target`.
> * **The Inspector prints `auth_required` after a successful login.** Your server refused the new token. The command prints the same message for a `401` and a `403`. To see which one it is, send the token with `curl -i -X POST http://localhost:3000/mcp -H "Content-Type: application/json" -H "Authorization: Bearer <token>"`.
> * **The Inspector still fails after you fix the configuration.** It keeps tokens and client details between runs. Add `--relogin` to discard them.
> * **Every token gets a `401`.** Decode a test token. `iss` must be exactly the same as `ISSUER`, and `aud` must contain exactly the expected audience, `http://localhost:3000/mcp` in the examples. If the token isn't a JWT, see [Opaque Tokens](#opaque-tokens). Check too that the clocks of the two servers agree.
> * **Every token gets a `403`.** If the response has an `insufficient_scope` error, the token's `scope` claim doesn't contain `mcp:tools`. Some authorization servers use a claim such as `scp`, or an array instead of a string. Change the code that reads the claim. If the token uses a shorter name than clients request, convert it to the full name there. If there is no such error, the `Host` or `Origin` header might have been refused. For a refused `Host`, the Python SDK answers `421` and ASP.NET Core answers `400`.
> * **The client refuses to start the flow.** Check that the authorization server metadata has `code_challenge_methods_supported` and that its `issuer` matches the PRM document.

## Common Pitfalls and How to Avoid Them

Read [Security Best Practices](/docs/2026-07-28/tutorials/security/security_best_practices) for attacks and how to prevent them, and [Security Considerations](/specification/2026-07-28/basic/authorization/security-considerations) for the requirements in the specification. These topics matter most in the following cases:

* **Your server calls other APIs**: It must get a separate token for each of them. See [Token Passthrough](/docs/2026-07-28/tutorials/security/security_best_practices#token-passthrough).
* **Your server proxies OAuth with one static client ID**: It must get the user's consent for each MCP client. See [Confused Deputy Problem](/docs/2026-07-28/tutorials/security/security_best_practices#confused-deputy-problem).
* **Your tools return state handles**: See [State Handle Hijacking](/docs/2026-07-28/tutorials/security/security_best_practices#state-handle-hijacking).
* **You build a client**: See [Mix-Up Attacks](/docs/2026-07-28/tutorials/security/security_best_practices#mix-up-attacks), [OAuth Authorization URL Validation](/docs/2026-07-28/tutorials/security/security_best_practices#oauth-authorization-url-validation), and [Server-Side Request Forgery](/docs/2026-07-28/tutorials/security/security_best_practices#server-side-request-forgery-ssrf).

The list below covers other common mistakes in a protected server and its authorization server:

* **Don't write your own token validation**. Use well-tested libraries for signature checks, claims validation, and authorization decisions.
* **Always validate the audience**. A correctly signed token from your authorization server might be meant for another service. Compare the audience exactly with your server's URL, or with the identifier your authorization server uses for this server only. Don't accept a value that several servers share, such as `api`.
* **Accept only access tokens**. Never accept an ID token. If your authorization server follows [RFC 9068](https://datatracker.ietf.org/doc/html/rfc9068), check that the token's `typ` header is `at+jwt` or `application/at+jwt`. The examples don't check it, because many authorization servers use another value.
* **Accept only one issuer**. Reject tokens from other issuers or tenants, unless your server is meant to be multi-tenant.
* **Return complete challenges**. Where your SDK allows it, include `resource_metadata` and `scope` in `401` and `403` challenges. List every scope the operation needs at once. Leave `offline_access` out of challenges and `scopes_supported`, because your server doesn't need refresh tokens.
* **Return `5xx` during an outage**. If your server can't reach the JWKS or introspection endpoint, return a `5xx` status, as the TypeScript and Python examples do. The C# example does this only until it has downloaded the keys once. A `401` makes users log in again, and that doesn't fix the problem.
* **Separate client and server credentials**. Don't use your MCP server's introspection credentials in end-user flows.
* **Don't log credentials**. Remove `Authorization` headers, tokens, authorization codes, and secrets from your logs. Return generic errors to clients and keep the details in your own logs.
* **Restrict Dynamic Client Registration**. If your authorization server supports [DCR](#client-registration-approaches) with an open `registration_endpoint`, anyone can register a client. Disable DCR if your clients don't depend on it. Otherwise, restrict registration with controls such as trusted hosts and rate limits.

## Related Standards and Documentation

MCP authorization builds on these specifications:

* **[OAuth 2.1](https://datatracker.ietf.org/doc/html/draft-ietf-oauth-v2-1-13)**: The core authorization framework
* **[RFC 9728](https://datatracker.ietf.org/doc/html/rfc9728)**: Protected Resource Metadata
* **[RFC 8414](https://datatracker.ietf.org/doc/html/rfc8414)**: Authorization Server Metadata
* **[OpenID Connect Discovery 1.0](https://openid.net/specs/openid-connect-discovery-1_0.html)**: The alternative to RFC 8414
* **[RFC 8707](https://datatracker.ietf.org/doc/html/rfc8707)**: Resource Indicators
* **[RFC 9207](https://datatracker.ietf.org/doc/html/rfc9207)**: Authorization Server Issuer Identification
* **[OAuth Client ID Metadata Document](https://datatracker.ietf.org/doc/html/draft-ietf-oauth-client-id-metadata-document-00)**: Client IDs that are URLs
* **[RFC 6750](https://datatracker.ietf.org/doc/html/rfc6750)**: Bearer Token Usage

For more details, see:

* [Authorization Specification](/specification/2026-07-28/basic/authorization)
* [Security Best Practices](/docs/2026-07-28/tutorials/security/security_best_practices)
* [Authorization Extensions](/extensions/auth/overview), for machine-to-machine and enterprise-managed authorization
* [Available MCP SDKs](/docs/2026-07-28/sdk)