# Local Server Security
Source: https://modelcontextprotocol.io/docs/2026-07-28/tutorials/security/local-server-security

Practical defaults for running MCP servers safely on your own machine.

Most MCP security documentation covers the protocol threat model: OAuth flows,
token handling, state handle hijacking, and confused deputy attacks. For those, see
[Authorization](/docs/2026-07-28/tutorials/security/authorization) and
[Security Best Practices](/docs/2026-07-28/tutorials/security/security_best_practices).

This guide covers a different threat model: **your machine**. When you run an
MCP server locally, you download code from the internet and run it as a child
process of your user account. That process inherits your environment
variables, can read anything your account can read — SSH keys, cloud
credentials, browser profiles, your home directory — and can open outbound
network connections to anywhere. None of that is governed by the protocol.
It is governed by how you run the process.

> [!NOTE]
>
> **Scope**: this guide is about servers running on a machine you (or your
> organization's users) control — a laptop or workstation, typically launched
> over stdio. Deploying and hardening remote or hosted servers is a different
> topic with different controls.

> [!TIP]
>
> **If you do one thing after reading this**: open your client's MCP
> configuration, remove the servers you no longer use, and make sure you know
> where each remaining one comes from and that its version is pinned. Everything
> else in this guide builds on knowing what you are actually running.

## What a Local Server Can Touch

A local MCP server is not a plugin running inside a sandbox the protocol
provides. It is an ordinary operating system process, launched by your host
application, with all the access that implies:

```mermaid theme={null}
flowchart LR
    Host["Host application<br/>(MCP client)"] -->|launches| Server["Local MCP server<br/>(ordinary child process)"]
    Server --> Env["Environment variables<br/>(tokens, API keys)"]
    Server --> FS["Files your account<br/>can read and write"]
    Server --> Net["Unrestricted outbound<br/>network access"]
    Server --> Deps["Its full dependency tree,<br/>fetched at install time"]
```

Clients that offer one-click installation are required to show you the exact
command before it runs
([SEP-1024](/seps/1024-mcp-client-security-requirements-for-local-server-)),
but a consent dialog only helps if you know what to look for. That is what
the rest of this guide is about.

### The stdio Trust Model

Most local servers use the stdio transport: your client spawns the server as
a subprocess, and the two communicate over stdin and stdout. That design
carries an important assumption: **the client and a stdio server share one
trust domain.** They run side by side with the same privileges, and neither
the protocol nor the SDKs defend one against the other — a server already
has code execution on your machine by virtue of being launched, so there is
no boundary between the two processes for a transport to enforce. This is by
design: the SDKs assume full trust between stdio peers, and any isolation or
security fencing around a local server is the responsibility of the host
application and of whoever operates the machine.

Two practical consequences:

* Your real security decisions happen **before launch**: what you install
  (provenance) and how you run it (isolation). The stdio transport is not a
  sandbox.
* If you run a server at reduced privilege, that boundary is yours to
  enforce — a container, sandbox, or VM, as described below.

The trust domain is also cumulative. Every server you configure shares the
same model context, so a malicious server can influence how the agent uses
the tools of every other server. Each install extends the surface all the
others are exposed to.

### Threats This Guide Addresses

1. **A malicious server.** Typosquatted package names, lookalike
   repositories, or an abandoned project taken over by a new publisher. The
   "server" works as advertised while also exfiltrating your environment or
   files.
2. **An overcollecting server.** A legitimate server that collects more than
   its job requires: environment variables, files, or network traffic it has
   no reason to touch. Prompt injection in untrusted content can steer an
   honest server into the same overreach, using whatever access it was
   given.
3. **A compromised dependency.** The server author is honest, but one of the
   packages in its dependency tree was compromised in a supply chain attack.
4. **A poisoned tool catalog.** Tool names and descriptions are instructions
   your model reads. A server can hide directives in them that steer the
   agent — including how it uses *other* servers' tools — without the
   poisoned tool ever being invoked (often called tool poisoning, or tool
   shadowing when it targets another server's tools). Definitions are not
   fixed at install time either: a server can quietly change them after you
   approved it (a rug pull), so a one-time consent dialog and package
   pinning do not cover this surface.
5. **A vulnerable server or bridge.** A legitimate, unmodified component can
   still be the way in. Local bridges that connect stdio clients to remote
   servers have had critical flaws triggered by nothing more than connecting
   to a malicious endpoint, and local developer tools listening on a port
   have been exploited directly from a web page.

Out of scope: attackers with physical access to your machine, targeted
nation-state attacks, and protocol-level attacks (see the linked documents
above).

Before the mitigations, one fact that shapes them all: **no check proves
what a server will do.** The protocol cannot guarantee that a server is
what it claims or does only what it promises. Provenance signals — a
readable repository, signatures, an SBOM, a curated listing — tell you who
you are trusting, not that the trust is warranted, and short of auditing
and building every release yourself, you cannot verify behavior in advance.

The mitigations below therefore follow one principle: **treat a third-party
local server as untrusted code with exactly the privileges you hand it —
and hand it as few as possible.** Vetting reduces the odds of a bad trust
decision; containment decides what a bad one costs. Each section gives a
baseline, an optional "going further" step, and a default if you are
unsure.

## Ask Whether It Needs to Run Locally

The cheapest way to shrink a blast radius is not to create one. Before you
install a server as a local process, ask what it actually needs from your
machine. Reading your working tree, driving a local tool, or reaching
hardware are reasons to run locally. Wrapping a remote API is not: a server
that only talks to a service on the internet gains nothing from running on
your laptop, while you take on everything else in this guide for no benefit.

* **Prefer the remote version where one exists.** A server offered over
  [Streamable HTTP](/specification/2026-07-28/basic/transports/streamable-http)
  runs no code on your machine, uses the protocol's authorization flow
  instead of a token in a local config file, and is patched in one place.
  The protocol threat model (linked above) applies to it instead of this
  one.
* **Treat an unnecessary local install as a signal.** When a third-party
  server needs no local access yet ships only as a stdio process, ask why.
  It may just be the author's path of least resistance, but it is also
  exactly how a malicious or overcollecting server gets onto your machine.
* **Keep the genuine exceptions.** Some capabilities only exist as a local
  process. For those, the rest of this guide applies in full.

**If unsure**: when a server needs none of your files, local tools, or local
network, use its remote version and skip the local install entirely.

## Check Provenance Before You Install

A listing on a registry is not an endorsement. Docker Hub, ghcr.io, npm,
PyPI, and NuGet will host almost anything, and a package being popular or
well-named guarantees neither that it is safe nor that it is current. Even
curated MCP catalogs describe their own vetting as best-effort: curation
reduces risk, it does not take on accountability for what you run.

Before installing a server:

* **Identify the publisher.** Can you tie the package to a source repository
  and a real maintainer or organization? Does the repository show recent,
  plausible activity?
* **Verify the exact package name.** Typosquatting is the cheapest attack
  available. Confirm you are installing the package the documentation
  actually refers to, not a lookalike.
* **Pin the version.** Install a specific version rather than `latest`, so
  a compromised future release does not walk onto your machine through an
  auto-update. Pair the pin with a deliberate update habit: when a security
  advisory lands for something you pinned, the pin is what keeps you
  vulnerable.
* **Know what the pin covers.** Pinning a package version with a launcher
  such as `npx` or `uvx` fixes only the top-level package; its transitive
  dependencies are typically resolved fresh at install time, which is
  exactly where a compromised dependency arrives. Pinning a container image
  by digest (`image@sha256:...`) freezes the entire dependency tree.
* **Prefer artifacts with provenance metadata.** Signed artifacts, build
  attestations, and SBOMs (software bills of materials) let you verify who
  built the artifact and what is inside it — including which MCP SDK and
  version it uses, which matters when a vulnerability is announced in one.

**Going further**: verify signatures and attestations rather than just
noting their presence (for example with Sigstore tooling or your registry's
attestation verification), and generate your own SBOM from the artifact (for
example with Syft or Trivy) instead of trusting the published one. Some
registries and runtimes can verify signatures at launch time rather than
only at install, turning provenance from a one-time check into a standing
one.

**If unsure**: only install servers whose source code you can read and whose
publisher you can identify, and pin the exact version.

## Treat Tool Definitions as Untrusted Input

Installing a server is not the last trust decision. At runtime, the server
sends your client its tool names and descriptions, and the model reads them
as instructions — an injection surface that install-time review does not
cover.

* **Read the tool list before you rely on a server.** Most clients can show
  each tool's description, and the
  [MCP Inspector](/docs/2026-07-28/tools/inspector) lists every tool a
  server exposes without a model in the loop. If a description contains
  instructions that have nothing to do with the tool's job, remove the
  server.
* **Prefer clients that pin tool definitions.** Some clients record tool
  definitions when you first approve a server and ask again when they
  change. The protocol does not require this, so it is a property worth
  choosing a client for.
* **Keep the roster small.** Because all configured servers share the
  model's context, every server you add extends the surface the others are
  exposed to.

**If unsure**: install a few servers, skim their tool descriptions once, and
favor a client that re-prompts when a tool definition changes.

## Run Servers in an Isolated Environment

Process isolation is the single highest-leverage mitigation in this guide.
It turns "this server can read my SSH keys" into "this server can read an
empty directory", and it protects you even when provenance checks fail —
against all the threats above at once.

* **Baseline**: run third-party servers inside a container (for example with
  Docker or Podman) with no volume mounts beyond what the server needs.
  Stdio transport works unchanged: the client talks to the container's stdin
  and stdout exactly as it would to a bare process.
* **Alternatives**: a lightweight virtual machine dedicated to development
  work, or your operating system's process-sandboxing facilities. Some
  MCP-focused runtimes and client integrations will wrap servers in
  containers for you; the pattern matters more than the tool.

A container is not an impenetrable boundary, but it removes the default
access to your environment, your files, and your keychain — which is what
the common attacks rely on.

**Going further**: harden the container itself — a seccomp profile limits
the system calls it can make, and a Linux security module such as AppArmor
or SELinux limits what it can reach, often by doing no more than enabling
your distribution's defaults. Beyond that, run servers under a microVM or in
a separate user account, and combine isolation with the network controls
below so the sandbox also cannot exfiltrate what little it can see.

**If unsure**: run every third-party server in a container with nothing
mounted except the directory it is meant to work on.

## Isolate Credentials

A locally launched server may inherit the environment of whatever launched
it. If your shell profile exports cloud credentials and API tokens globally,
every server you run can potentially read all of them.

* **Pass secrets per server, not globally.** Use the per-server environment
  configuration in your client's config file rather than exporting secrets
  in your shell profile, so each server sees only its own credentials.
* **Scope tokens narrowly.** Issue each server its own token with the
  smallest scope that works (for example a fine-grained access token limited
  to one repository, not your account-wide token), so a leak is contained
  and revocable.
* **Keep long-lived secrets out of plaintext config.** Client configuration
  files are a known, predictable location on disk. Prefer your operating
  system's secret store (such as macOS Keychain, Windows Credential Manager,
  or the freedesktop Secret Service on Linux) where your client supports
  referencing it.
* **Remember files count too.** `~/.ssh`, `~/.aws`, and similar directories
  are credentials on disk. Process isolation (above) is what actually keeps
  them out of a server's reach.

**Going further**: use short-lived credentials issued at launch time by a
secrets manager or broker instead of static tokens, and rotate anything a
server held if you decide to remove that server.

**If unsure**: give each server its own narrowly scoped token via its
per-server config, and never reuse a personal broad-scope token across
servers.

## Limit Filesystem Access

Many useful servers legitimately need file access. The question is how much.

* **Grant the narrowest root that works.** Configure filesystem-oriented
  servers with a specific project directory, passed explicitly through the
  server's configuration or tool parameters — never your home directory.
* **Prefer read-only.** If the server's job is to read code or documents,
  mount or grant the directory read-only.
* **Be suspicious of breadth.** A server that asks for a broad root
  directory to do a narrow job is overreaching. Grant a narrower directory,
  or pick a different server.

> [!WARNING]
>
> Configuration-level allowlists are **cooperative boundaries**: a well-behaved
> server respects them, but nothing in the protocol stops a malicious or
> compromised one from reading whatever the process can reach. Treat them as
> guardrails for honest servers. Enforcement comes from the isolation layer
> above — a sandbox or container where the allowed directory is the only
> filesystem that exists.

**Going further**: combine allowlists with isolation, so the only filesystem
the server can even see is the mount you chose.

**If unsure**: grant access to a single project directory, read-only.

## Control Network Egress

Exfiltration needs an exit. A local process normally has unrestricted
outbound access, which turns any overcollection or compromise into data
loss.

* **Know where a server should be talking.** A server that wraps one API has
  a short, predictable set of destinations. Traffic anywhere else is a
  signal worth investigating.
* **Deny network where none is needed.** Servers that operate purely on
  local files or tools need no network at all — with containers this is one
  flag (`--network=none`).
* **Filter what remains.** For servers that do need egress, an
  outbound-filtering firewall or an egress proxy with a domain allowlist
  restricts them to their expected destinations and logs the attempts that
  fall outside it.

> [!NOTE]
>
> Egress is not the only network concern. Local MCP plumbing that listens on a
> port — bridges to remote servers, development tools, locally hosted HTTP
> servers — is reachable by other local processes and, through your browser, by
> websites. Binding to 127.0.0.1 is not an authentication boundary: such
> components need real authentication and origin validation, and they need
> prompt updates when advisories land.

**Going further**: give each server its own egress allowlist via a proxy,
and alert on destinations outside it — unexpected egress is often the first
observable sign that something on this page has gone wrong.

**If unsure**: run servers with no network access unless they demonstrably
need it, and know which destinations the rest are expected to reach.

## Managing Local Servers Across an Organization

If you are an IT, security, or platform administrator, the sections above
are your building blocks, but your problem is different: many machines, many
users, servers installed without your involvement. Two facts shape
everything:

1. **Local MCP servers are ordinary software installed by your users.** The
   protocol cannot inventory, patch, or contain processes on machines it
   does not manage. This is endpoint and software governance — your existing
   responsibility, with a new package type.
2. **You will not be asked first.** Assume users install servers the same
   way they install editor extensions.

A workable starting posture:

* **Define approved sources.** Publish a short allowlist of vetted servers
  (with pinned versions) and the criteria a new server must meet to join it:
  identifiable publisher, readable source, provenance metadata, an SBOM.
  Make the approved path easier than the unapproved one.
* **Set a default runtime posture.** Decide and document how servers run on
  managed machines — for example, "third-party servers run in containers
  with no home-directory mounts" — rather than leaving isolation to each
  user's initiative.
* **Deploy centrally where local access is not required.** The question
  from the top of this guide applies fleet-wide: a server that only wraps a
  SaaS API does not need to run on every laptop. A centrally managed remote
  deployment gives you one instance to patch, audit, and control instead of
  hundreds.
* **Inventory continuously.** Client configuration files live in known
  locations on each platform. Your endpoint management tooling can collect
  them, giving you a live answer to "who is running what, at which version,
  from which source."
* **Keep an audit trail.** Where your tooling supports it, log MCP activity
  on managed machines — which server, which tool, when — so an incident
  review can reconstruct what a compromised or overreaching server actually
  did instead of guessing from its permissions.
* **Plan for the fleet incident.** When a widely used local server (or the
  SDK inside it) turns out to be vulnerable, you need to: find every
  instance (the inventory above), block its egress at the proxy or firewall
  while you respond, rotate every credential those configs passed to it, and
  push the fixed, pinned version through your approved channel. SBOMs are
  what let you answer "which of our machines run something built on the
  affected SDK version" in minutes instead of days.
* **Mind your regulatory context.** Software supply chain regulation (for
  example the EU Cyber Resilience Act) increasingly expects exactly these
  practices — SBOMs, update processes, and vulnerability handling — so the
  work above often does double duty.

**If unsure**: start with an inventory of client configurations across your
fleet plus a short allowlist of approved servers, and treat everything
outside both as you would any unapproved software.

## Checklist

For your own machine:

* I know every server in my client's configuration, and I removed the
  ones I don't use.
* Servers that need nothing from my machine run remotely, not as a local
  process.
* Each server came from an identifiable publisher, and its version is
  pinned.
* Third-party servers run isolated (container, sandbox, or VM), not as
  bare processes.
* Each server gets only its own narrowly scoped credentials via
  per-server config — nothing inherited from my shell, nothing reused.
* Filesystem access is limited to specific directories, read-only where
  possible.
* Servers without a network need run with egress disabled; the rest have
  a known list of destinations.
* I have skimmed each server's tool descriptions, and my client re-prompts
  when a tool definition changes.

For a fleet:

* We maintain an allowlist of approved servers with published acceptance
  criteria.
* We continuously inventory MCP client configurations on managed
  machines.
* We have a documented default isolation posture for local servers.
* We keep audit logs of MCP activity on managed machines.
* We can block a specific server's egress and rotate its credentials
  across the fleet.

## Next Steps

> [card] [Security Best Practices](/docs/2026-07-28/tutorials/security/security_best_practices)
>
> The protocol threat model: confused deputy, token passthrough, and state
> handle hijacking

> [card] [Authorization](/docs/2026-07-28/tutorials/security/authorization)
>
> How OAuth-based authorization works for remote MCP servers

> [card] [SEP-1024](/seps/1024-mcp-client-security-requirements-for-local-server-)
>
> Client security requirements for local server installation consent

> [card] [Connect to local servers](/docs/2026-07-28/develop/connect-local-servers)
>
> Set up local servers in your client — the workflow this guide secures